# Connectors

## Local MCP Server

This plugin uses a **local MCP server** instead of a remote connector.
The PDF server runs on your machine via `npx`.

| Category | Server | How it runs |
|----------|--------|-------------|
| PDF viewer & annotator | `@modelcontextprotocol/server-pdf` | Local stdio via `npx` (auto-installed) |

### Requirements
- Node.js >= 18
- Internet access for remote PDFs (arXiv, bioRxiv, etc.)
- No API keys or authentication needed
